# CLAUDE.md files

Real `CLAUDE.md` files people on the team use, one folder per file, each with commentary: what the project is, which instructions earn their place, which ones we removed and why.

Each entry follows [`_template/README.md`](../../_template/README.md). Files are scrubbed of anything project-internal before they land here, so some may be lightly edited from the original.
